# Asana REST API — Endpoint Reference

All endpoints are rooted at `https://app.asana.com/api/1.0`. Every request carries
`Authorization: Bearer ${ASANA_TOKEN}` (the value is injected by the runtime — a placeholder is
fine) and `Accept: application/json`; write requests add `Content-Type: application/json`.

Reads return `{"data": ...}`; writes send `{"data": {...}}` and may add an `{"options": {...}}`
sibling (`opt_fields`, `opt_pretty`). Errors return `{"errors": [...]}`. Objects are keyed by string
`gid`. Compact records carry only `gid`, `name`, `resource_type` — expand with `opt_fields`.

Official docs: `https://developers.asana.com/reference/rest-api-reference`.

## Table of contents

- [Users & workspaces](#users--workspaces)
- [Projects & sections](#projects--sections)
- [Tasks](#tasks)
- [Task search](#task-search)
- [Stories (comments & activity)](#stories-comments--activity)
- [Subtasks & dependencies](#subtasks--dependencies)
- [Tags](#tags)
- [Attachments](#attachments)
- [Custom fields](#custom-fields)
- [Teams & portfolios](#teams--portfolios)
- [Webhooks](#webhooks)
- [Batch API](#batch-api)
- [Audit log events](#audit-log-events)
- [Cross-cutting notes](#cross-cutting-notes)

---

## Users & workspaces

- **`GET /users/me`** — The authenticated user. Add `opt_fields=name,email,workspaces.name` to get the workspaces they belong to.
- **`GET /users`** — Users in a workspace. Params: `workspace` (required), `opt_fields`.
- **`GET /users/{user_gid}`** — One user. `user_gid` may be `me` or an email address.
- **`GET /workspaces`** — Workspaces and organizations the caller belongs to.
- **`GET /workspaces/{workspace_gid}`** — One workspace. `is_organization` distinguishes an org from a bare workspace.
- **`GET /workspaces/{workspace_gid}/users`** — Members of a workspace.

## Projects & sections

- **`GET /projects`** — List. Params: `workspace` or `team`, `archived` (bool), `opt_fields`.
- **`GET /projects/{project_gid}`** — One project: `name`, `notes`, `owner`, `members`, `current_status_update`, `due_on`, `public`, `color`.
- **`POST /projects`** — Create. Body `data`: `name`, `workspace` (or `team`), `notes`, `public`, `color`, `default_view`.
- **`PUT /projects/{project_gid}`** — Update (send only changed fields under `data`).
- **`DELETE /projects/{project_gid}`** — Delete the project.
- **`GET /projects/{project_gid}/tasks`** — Tasks in a project (offset-paginated); same rows as `GET /tasks?project=`.
- **`GET /projects/{project_gid}/sections`** — Sections, in board/list order.
- **`POST /projects/{project_gid}/sections`** — Create a section. Body `data`: `name`, optional `insert_before`/`insert_after`.
- **`GET /sections/{section_gid}`** — One section. **`PUT`** to rename, **`DELETE`** to remove.
- **`POST /sections/{section_gid}/addTask`** — Move a task into the section. Body `data`: `task`, optional `insert_before`/`insert_after`.
- **`GET /projects/{project_gid}/project_statuses`** — Status updates posted on a project.

## Tasks

- **`GET /tasks`** — Multiple tasks. Requires `project` OR `tag` OR `section` OR (`assignee` + `workspace`). Optional `completed_since`, `modified_since`, `opt_fields`. `scripts/asana_tasks.sh` drives this.
- **`GET /tasks/{task_gid}`** — One task; expand with `opt_fields`.
- **`POST /tasks`** — Create. Body `data` requires `workspace` OR `projects` OR `parent`, plus any of `name`, `notes`/`html_notes`, `assignee`, `due_on`/`due_at`, `start_on`, `followers`, `custom_fields`.
- **`PUT /tasks/{task_gid}`** — Update or complete (`{"data":{"completed":true}}`); replaces only sent fields.
- **`DELETE /tasks/{task_gid}`** — Delete (moves the task to the trash).
- **`POST /tasks/{task_gid}/addProject`** — Add to a project. Body `data`: `project`, optional `section`, `insert_before`/`insert_after`.
- **`POST /tasks/{task_gid}/removeProject`** — Remove from a project. Body `data`: `project`.
- **`POST /tasks/{task_gid}/addFollowers`** / **`POST /tasks/{task_gid}/removeFollowers`** — Body `data`: `followers` (user gids).
- **`POST /tasks/{task_gid}/setParent`** — Re-parent a task. Body `data`: `parent`, optional positioning.
- **`GET /tasks/{task_gid}/projects`** — Projects a task belongs to.

Key task fields (request via `opt_fields`): `name`, `notes`, `html_notes`, `completed`,
`completed_at`, `assignee`, `assignee_status`, `due_on`, `due_at`, `start_on`, `projects`,
`memberships` (project + section), `parent`, `num_subtasks`, `tags`, `custom_fields`,
`dependencies`, `dependents`, `followers`, `permalink_url`, `created_at`, `modified_at`.

## Task search

- **`GET /workspaces/{workspace_gid}/tasks/search`** — Advanced search, **premium only**. Filters: `text`, `assignee.any`/`.not`, `projects.any`/`.all`/`.not`, `sections.any`, `tags.any`, `completed`, `due_on`/`due_on.before`/`.after`, `created_at.*`, `modified_at.*`, `is_subtask`, and custom-field predicates `custom_fields.{gid}.*`. Sort: `sort_by` (`due_date`, `created_at`, `completed_at`, `modified_at`, `likes`), `sort_ascending`. No offset pagination; max 100 unstable-ordered results — page manually by sorting on `created_at` and adding `created_at.before`.

## Stories (comments & activity)

- **`GET /tasks/{task_gid}/stories`** — Comments and system activity (offset-paginated). Each story has `type` (`comment`/`system`), `resource_subtype` (e.g. `comment_added`), `text`/`html_text`, `created_by`, `created_at`.
- **`POST /tasks/{task_gid}/stories`** — Add a comment. Body `data`: `text` (plain) or `html_text` (rich). Only comment stories can be created; returns `201`.
- **`GET /stories/{story_gid}`** — One story.
- **`PUT /stories/{story_gid}`** — Edit your own comment. **`DELETE /stories/{story_gid}`** — delete it.

## Subtasks & dependencies

- **`GET /tasks/{task_gid}/subtasks`** — Subtasks of a task.
- **`POST /tasks/{task_gid}/subtasks`** — Create a subtask. Body `data`: `name`, etc. (inherits the parent's workspace).
- **`POST /tasks/{task_gid}/addDependencies`** / **`addDependents`** — Body `data`: `dependencies`/`dependents` (task gids). `removeDependencies`/`removeDependents` are the counterparts.

## Tags

- **`GET /workspaces/{workspace_gid}/tags`** — Tags in a workspace.
- **`POST /tags`** — Create. Body `data`: `name`, `workspace`.
- **`GET /tasks/{task_gid}/tags`** — A task's tags.
- **`POST /tasks/{task_gid}/addTag`** / **`POST /tasks/{task_gid}/removeTag`** — Body `data`: `tag` (gid).
- **`GET /tags/{tag_gid}/tasks`** — Tasks carrying a tag.

## Attachments

- **`GET /tasks/{task_gid}/attachments`** — Attachments on a task (`name`, `download_url`, `view_url`, `host`).
- **`GET /attachments/{attachment_gid}`** — One attachment's metadata.
- **`POST /attachments`** — Upload. Use `multipart/form-data`, **not** JSON, so call `curl` directly (the `asana` helper sets a JSON content type): `-F "parent=TASK_GID" -F "file=@-;filename=report.pdf;type=application/pdf" < /path/to/file`. Send the file on stdin with a plain name you typed and its `type` (`application/octet-stream` if unsure), never as `file=@NAME` or with the original name in `filename=`: curl reads `,`, `;` and `"` in a name as more files and options. For a file someone else named, get the path into `$f` (`find DIR -type f`, which skips symlinks) and use `< "$f"`. To attach an external link instead, send `--form-string` fields `resource_subtype=external`, `parent`, `url`, `name`.

## Custom fields

- **`GET /workspaces/{workspace_gid}/custom_fields`** — Custom fields defined in a workspace.
- **`GET /custom_fields/{custom_field_gid}`** — One field, including `enum_options`.
- **`POST /custom_fields/{custom_field_gid}/enum_options`** — Add an enum option.
- Set values on a task via `PUT /tasks/{gid}` with `data.custom_fields` = `{"{field_gid}": value}` — `value` is a string/number, an enum-option `gid`, or `null` to clear.

## Teams & portfolios

- **`GET /organizations/{workspace_gid}/teams`** — Teams in an organization.
- **`GET /users/{user_gid}/teams`** — A user's teams. Param: `organization` (required).
- **`GET /teams/{team_gid}`** — One team. **`GET /teams/{team_gid}/projects`** — its projects.
- **`GET /portfolios`** — Portfolios. Params: `workspace`, `owner` (both required).
- **`GET /portfolios/{portfolio_gid}/items`** — Projects/portfolios inside a portfolio.

## Webhooks

- **`POST /webhooks`** — Create. Body `data`: `resource` (gid to watch), `target` (your HTTPS URL), optional `filters`. Asana sends a handshake `POST` to `target` with an `X-Hook-Secret` header — echo that header back with `200` to confirm. Later deliveries carry `X-Hook-Signature` (HMAC-SHA256 of the body).
- **`GET /webhooks`** — List. Param: `workspace` (required).
- **`GET /webhooks/{webhook_gid}`** — One webhook. **`DELETE /webhooks/{webhook_gid}`** — remove it.

## Batch API

- **`POST /batch`** — Up to 10 sub-requests in one call. Body `data.actions[]`: each is `{relative_path, method, data?, options?}`, with `relative_path` rooted at `/api/1.0`. Returns an array of `{status_code, body, headers}` in request order. Each action counts as a separate request against the standard per-minute rate limiter and the concurrent request limiter (a 10-action batch consumes 10 requests); the whole batch returns `429` if any action would exceed limits.

## Audit log events

- **`GET /workspaces/{workspace_gid}/audit_log_events`** — Organization audit trail (Enterprise). Params: `start_at`, `end_at`, `event_type`, `actor_type`, `actor_gid`, `resource_gid`. Streams via `next_page` even when momentarily empty.

---

## Cross-cutting notes

**The `data` envelope.** Reads return `{"data": ...}`; writes send `{"data": {...}}` and return the
result under `data`. Errors return `{"errors": [{"message","help","phrase"}]}` with no `data`.
Always read `.data` (or check `.errors`), never the top level.

**`gid`, not name or `id`.** Resources are referenced by their string `gid`; the legacy numeric `id`
is gone. Resolve names to gids via the list endpoints (workspaces, projects, users, tags) before
referencing them.

**`opt_fields` / `opt_pretty`.** Responses are *compact* (`gid`, `name`, `resource_type`) unless you
pass `opt_fields` — a comma-separated list using dot-notation for relations (`assignee.name`,
`memberships.section.name`) and a `(a|b)` group operator. `gid` is always present. On GET, append to
the query string; on POST/PUT, nest under an `options` object beside `data`. `opt_pretty=true`
indents the JSON (development only).

**Dates.** `due_on` and `start_on` are dates (`YYYY-MM-DD`); `due_at` is an ISO 8601 timestamp.
`completed_since` and `modified_since` accept ISO 8601 or the literal `now`.

**Rich text.** `html_notes` (tasks) and `html_text` (stories) use Asana's HTML subset — a restricted
tag set wrapped in a single `<body>…</body>`. Plain `notes`/`text` are unformatted.

**`me`.** Most user-valued params accept the literal `me` for the authenticated user
(`assignee=me`, `assignee.any=me`).

**Pagination & limits.** Collection GETs page via `limit` (1-100) plus an opaque `offset` from
`next_page` (see `SKILL.md`, Pagination). Search does not paginate. Rate limits are per
workspace + token: 150/min free, 1500/min paid, 60/min for search, plus a cost-based limiter; `429`
carries `Retry-After`.
